---
title: Create Skill
url: https://platform.claude.com/docs/en/api/skills/create
---

# Create Skill

**POST** `/v1/skills`

Create Skill

## Headers

- `"anthropic-version": optional string`

  The version of the Claude API you want to use.

  Read more about versioning and our version history [here](https://platform.claude.com/docs/en/api/versioning?sdk=http).

- `"anthropic-workspace-id": optional string`

  Optional header to select the Workspace for this request. The value is a Workspace ID (for example, `wrkspc_011CZkZaBF1tNoB5wlCeusgy`).

  Only needed for credentials that can act on more than one Workspace. A credential that belongs to a specific Workspace may omit it; if sent, it must match that Workspace.

## Body parameters (form-data)

- `"files[]": array of file`

  Files to upload for the skill.

  All files must be in the same top-level directory and must include a SKILL.md file at the root of that directory.

- `display_name: optional string or null`

  Human-readable, single-line label for the Skill. Maximum 255 characters.
  Always set: derived from the SKILL.md frontmatter `name` when omitted at
  creation. Not unique.

## Returns

- `Skill object`

  - `type: "skill"`

    Object type.

    For Skills, this is always `"skill"`.

    default: skill

  - `id: string`

    Unique identifier for the skill.

    The format and length of IDs may change over time.

  - `created_at: string`

    ISO 8601 timestamp of when the skill was created.

    format: date-time

  - `display_name: string`

    Human-readable, single-line label for the Skill. Maximum 255 characters.
    Always set: derived from the SKILL.md frontmatter `name` when omitted at
    creation. Not unique.

  - `latest_version_id: string`

    ID of the newest Skill Version — what `latest` references resolve to. Always set: a Skill holds at least one version.

  - `source: SkillSource`

    Where the Skill comes from.

    Possible values:

    * `"custom"`: authored by the platform user; private to their workspace
    * `"anthropic"`: published by Anthropic; shared and read-only
    * `"anthropic_example"`: Anthropic-published sample Skill
    * `"plugin"`: resolved from an installed plugin

    - `type: "custom" or "anthropic" or "anthropic_example" or "plugin"`

      Where the Skill comes from.

      Possible values:

      * `"custom"`: authored by the platform user; private to their workspace
      * `"anthropic"`: published by Anthropic; shared and read-only
      * `"anthropic_example"`: Anthropic-published sample Skill
      * `"plugin"`: resolved from an installed plugin

      - `"custom"`

      - `"anthropic"`

      - `"anthropic_example"`

      - `"plugin"`

  - `updated_at: string`

    ISO 8601 timestamp of when the skill was last updated.

    format: date-time

## Errors

Any method can also return the general [HTTP errors](https://platform.claude.com/docs/en/api/errors?sdk=http).

Each code below is the value of `error.details.error_code` in the response body.

- `claude_code_key_creator_not_member` (HTTP status 400)

  The API key belongs to the Claude Code workspace, and the user who created it is no longer a member of the organization or of that workspace.

- `cmek_key_disabled` (HTTP status 400)

  The workspace's customer-managed encryption key is disabled or revoked. Re-enable the key, then retry.

- `cmek_key_network_blocked` (HTTP status 400)

  The key management service's network access controls blocked the request to the workspace's customer-managed encryption key. The key itself may be healthy.

- `organization_on_hold` (HTTP status 400)

  Anthropic has disabled the organization for trust and safety reasons. An organization disabled for any other reason, such as billing, does not get this code. `appeal_url`, when present, is where the organization can appeal.

- `storage_quota_exceeded` (HTTP status 400)

  The organization's file storage quota is exhausted. Delete files to free up space, then retry the upload.

- `cmek_context_unavailable` (HTTP status 503)

  The workspace's encryption settings could not be read, so the request was refused. Retry in a few minutes.

## Example

```bash
curl https://api.anthropic.com/v1/skills \
    -H 'Content-Type: multipart/form-data' \
    -H 'anthropic-version: 2026-10-21' \
    -H "Authorization: Bearer $ANTHROPIC_API_KEY" \
    -F 'files[]=@/path/to/file'
```

### Response (200)

```json
{
  "id": "skill_01JAbcdefghijklmnopqrstuvw",
  "created_at": "2024-10-30T23:58:27.427722Z",
  "display_name": "display_name",
  "latest_version_id": "latest_version_id",
  "source": {
    "type": "custom"
  },
  "type": "skill",
  "updated_at": "2024-10-30T23:58:27.427722Z"
}
```

## Example (Claude Platform on AWS)

```bash
curl https://aws-external-anthropic.$AWS_REGION.api.aws/v1/skills \
    -H 'Content-Type: multipart/form-data' \
    -H 'anthropic-version: 2026-10-21' \
    -H "Authorization: Bearer $ANTHROPIC_AWS_API_KEY" \
    -H "anthropic-workspace-id: $ANTHROPIC_AWS_WORKSPACE_ID" \
    -F 'files[]=@/path/to/file'
```

## Example (Google Cloud, Anthropic managed)

```bash
curl https://claude.googleapis.com/v1/projects/$ANTHROPIC_GOOGLE_CLOUD_PROJECT/locations/global/workspaces/$ANTHROPIC_GOOGLE_CLOUD_WORKSPACE_ID/invoke/v1/skills \
    -H 'Content-Type: multipart/form-data' \
    -H 'anthropic-version: 2026-10-21' \
    -H "Authorization: Bearer $(gcloud auth application-default print-access-token)" \
    -F 'files[]=@/path/to/file'
```

## Example (Microsoft Foundry)

```bash
curl https://$ANTHROPIC_FOUNDRY_RESOURCE.services.ai.azure.com/anthropic/v1/skills \
    -H 'Content-Type: multipart/form-data' \
    -H 'anthropic-version: 2026-10-21' \
    -H "api-key: $ANTHROPIC_FOUNDRY_API_KEY" \
    -F 'files[]=@/path/to/file'
```