---
title: Create Skill Version
url: https://platform.claude.com/docs/en/api/skills/versions/create
---

# Create Skill Version

**POST** `/v1/skills/{skill_id}/versions`

Create Skill Version

## Path parameters

- `skill_id: string`

  Unique identifier for the skill.

  The format and length of IDs may change over time.

## Headers

- `"anthropic-version": optional string`

  The version of the Claude API you want to use.

  Read more about versioning and our version history [here](https://platform.claude.com/docs/en/api/versioning?sdk=http).

- `"anthropic-workspace-id": optional string`

  Optional header to select the Workspace for this request. The value is a Workspace ID (for example, `wrkspc_011CZkZaBF1tNoB5wlCeusgy`).

  Only needed for credentials that can act on more than one Workspace. A credential that belongs to a specific Workspace may omit it; if sent, it must match that Workspace.

## Body parameters (form-data)

- `"files[]": array of file`

  Files to upload for the skill.

  All files must be in the same top-level directory and must include a SKILL.md file at the root of that directory.

## Returns

- `SkillVersion object`

  - `type: "skill_version"`

    Object type.

    For Skill Versions, this is always `"skill_version"`.

    default: skill_version

  - `id: string`

    Unique identifier for this Skill Version. The id addresses the version in
    paths and pins it in references.

  - `created_at: string`

    ISO 8601 timestamp of when the skill was created.

    format: date-time

  - `description: string`

    Description of the skill version.

    This is extracted from the SKILL.md file in the skill upload.

  - `name: string`

    The Skill's immutable kebab-case slug, set at creation from the first
    upload's SKILL.md frontmatter `name` (or its enclosing directory). Every
    later upload must resolve to the same value. Also the top-level directory
    of the Skill's mounted files and the base name of a downloaded archive.

  - `skill_id: string`

    Unique identifier for the skill.

    The format and length of IDs may change over time.

## Errors

Any method can also return the general [HTTP errors](https://platform.claude.com/docs/en/api/errors?sdk=http).

Each code below is the value of `error.details.error_code` in the response body.

- `claude_code_key_creator_not_member` (HTTP status 400)

  The API key belongs to the Claude Code workspace, and the user who created it is no longer a member of the organization or of that workspace.

- `cmek_key_disabled` (HTTP status 400)

  The workspace's customer-managed encryption key is disabled or revoked. Re-enable the key, then retry.

- `cmek_key_network_blocked` (HTTP status 400)

  The key management service's network access controls blocked the request to the workspace's customer-managed encryption key. The key itself may be healthy.

- `organization_on_hold` (HTTP status 400)

  Anthropic has disabled the organization for trust and safety reasons. An organization disabled for any other reason, such as billing, does not get this code. `appeal_url`, when present, is where the organization can appeal.

- `storage_quota_exceeded` (HTTP status 400)

  The organization's file storage quota is exhausted. Delete files to free up space, then retry the upload.

- `cmek_context_unavailable` (HTTP status 503)

  The workspace's encryption settings could not be read, so the request was refused. Retry in a few minutes.

## Example

```bash
curl https://api.anthropic.com/v1/skills/$SKILL_ID/versions \
    -H 'Content-Type: multipart/form-data' \
    -H 'anthropic-version: 2026-10-21' \
    -H "Authorization: Bearer $ANTHROPIC_API_KEY" \
    -F 'files[]=@/path/to/file'
```

### Response (200)

```json
{
  "id": "id",
  "created_at": "2024-10-30T23:58:27.427722Z",
  "description": "description",
  "name": "name",
  "skill_id": "skill_01JAbcdefghijklmnopqrstuvw",
  "type": "skill_version"
}
```

## Example (Claude Platform on AWS)

```bash
curl https://aws-external-anthropic.$AWS_REGION.api.aws/v1/skills/$SKILL_ID/versions \
    -H 'Content-Type: multipart/form-data' \
    -H 'anthropic-version: 2026-10-21' \
    -H "Authorization: Bearer $ANTHROPIC_AWS_API_KEY" \
    -H "anthropic-workspace-id: $ANTHROPIC_AWS_WORKSPACE_ID" \
    -F 'files[]=@/path/to/file'
```

## Example (Google Cloud, Anthropic managed)

```bash
curl https://claude.googleapis.com/v1/projects/$ANTHROPIC_GOOGLE_CLOUD_PROJECT/locations/global/workspaces/$ANTHROPIC_GOOGLE_CLOUD_WORKSPACE_ID/invoke/v1/skills/$SKILL_ID/versions \
    -H 'Content-Type: multipart/form-data' \
    -H 'anthropic-version: 2026-10-21' \
    -H "Authorization: Bearer $(gcloud auth application-default print-access-token)" \
    -F 'files[]=@/path/to/file'
```

## Example (Microsoft Foundry)

```bash
curl https://$ANTHROPIC_FOUNDRY_RESOURCE.services.ai.azure.com/anthropic/v1/skills/$SKILL_ID/versions \
    -H 'Content-Type: multipart/form-data' \
    -H 'anthropic-version: 2026-10-21' \
    -H "api-key: $ANTHROPIC_FOUNDRY_API_KEY" \
    -F 'files[]=@/path/to/file'
```