---
title: Delete Skill
url: https://platform.claude.com/docs/en/api/skills/delete
---

# Delete Skill

**DELETE** `/v1/skills/{skill_id}`

Delete Skill

## Path parameters

- `skill_id: string`

  Unique identifier for the skill.

  The format and length of IDs may change over time.

## Headers

- `"anthropic-version": optional string`

  The version of the Claude API you want to use.

  Read more about versioning and our version history [here](https://platform.claude.com/docs/en/api/versioning?sdk=http).

- `"anthropic-workspace-id": optional string`

  Optional header to select the Workspace for this request. The value is a Workspace ID (for example, `wrkspc_011CZkZaBF1tNoB5wlCeusgy`).

  Only needed for credentials that can act on more than one Workspace. A credential that belongs to a specific Workspace may omit it; if sent, it must match that Workspace.

## Returns

- `DeletedSkill object`

  - `type: "skill_deleted"`

    Deleted object type.

    For Skills, this is always `"skill_deleted"`.

    default: skill_deleted

  - `skill_id: string`

    ID of the deleted Skill.

  - `id: string`

    **Deprecated**: Use `skill_id` instead; `id` always has the same value.

    Unique identifier for the skill.

    The format and length of IDs may change over time.

## Errors

Any method can also return the general [HTTP errors](https://platform.claude.com/docs/en/api/errors?sdk=http).

Each code below is the value of `error.details.error_code` in the response body.

- `claude_code_key_creator_not_member` (HTTP status 400)

  The API key belongs to the Claude Code workspace, and the user who created it is no longer a member of the organization or of that workspace.

- `organization_on_hold` (HTTP status 400)

  Anthropic has disabled the organization for trust and safety reasons. An organization disabled for any other reason, such as billing, does not get this code. `appeal_url`, when present, is where the organization can appeal.

## Example

```bash
curl https://api.anthropic.com/v1/skills/$SKILL_ID \
    -X DELETE \
    -H 'anthropic-version: 2026-10-21' \
    -H "Authorization: Bearer $ANTHROPIC_API_KEY"
```

### Response (200)

```json
{
  "id": "skill_01JAbcdefghijklmnopqrstuvw",
  "skill_id": "skill_01JAbcdefghijklmnopqrstuvw",
  "type": "skill_deleted"
}
```

## Example (Claude Platform on AWS)

```bash
curl https://aws-external-anthropic.$AWS_REGION.api.aws/v1/skills/$SKILL_ID \
    -X DELETE \
    -H 'anthropic-version: 2026-10-21' \
    --aws-sigv4 "aws:amz:$AWS_REGION:aws-external-anthropic" \
    --user "$AWS_ACCESS_KEY_ID:$AWS_SECRET_ACCESS_KEY" \
    -H "x-amz-security-token: $AWS_SESSION_TOKEN" \
    -H "anthropic-workspace-id: $ANTHROPIC_AWS_WORKSPACE_ID"
```

## Example (Google Cloud, Anthropic managed)

```bash
curl https://claude.googleapis.com/v1/projects/$ANTHROPIC_GOOGLE_CLOUD_PROJECT/locations/global/workspaces/$ANTHROPIC_GOOGLE_CLOUD_WORKSPACE_ID/invoke/v1/skills/$SKILL_ID \
    -X DELETE \
    -H 'anthropic-version: 2026-10-21' \
    -H "Authorization: Bearer $(gcloud auth application-default print-access-token)"
```

## Example (Microsoft Foundry)

```bash
curl https://$ANTHROPIC_FOUNDRY_RESOURCE.services.ai.azure.com/anthropic/v1/skills/$SKILL_ID \
    -X DELETE \
    -H 'anthropic-version: 2026-10-21' \
    -H "api-key: $ANTHROPIC_FOUNDRY_API_KEY"
```