---
title: Delete Skill Version
url: https://platform.claude.com/docs/en/api/skills/versions/delete
---

# Delete Skill Version

**DELETE** `/v1/skills/{skill_id}/versions/{version}`

Delete Skill Version

## Path parameters

- `skill_id: string`

  Unique identifier for the skill.

  The format and length of IDs may change over time.

- `version: string`

  Identifies the skill version by its version ID.

  Requests carrying the `skills-2025-10-02` beta header address versions by their Unix epoch timestamp instead (e.g., "1759178010641129").

## Headers

- `"anthropic-version": optional string`

  The version of the Claude API you want to use.

  Read more about versioning and our version history [here](https://platform.claude.com/docs/en/api/versioning?sdk=http).

- `"anthropic-workspace-id": optional string`

  Optional header to select the Workspace for this request. The value is a Workspace ID (for example, `wrkspc_011CZkZaBF1tNoB5wlCeusgy`).

  Only needed for credentials that can act on more than one Workspace. A credential that belongs to a specific Workspace may omit it; if sent, it must match that Workspace.

## Returns

- `DeletedSkillVersion object`

  - `type: "skill_version_deleted"`

    Deleted object type.

    For Skill Versions, this is always `"skill_version_deleted"`.

    default: skill_version_deleted

  - `skill_version_id: string`

    ID of the deleted Skill Version.

  - `id: string`

    **Deprecated**: Use `skill_version_id` instead; `id` always has the same value.

    Unique identifier for this Skill Version. The id addresses the version in
    paths and pins it in references.

## Errors

Any method can also return the general [HTTP errors](https://platform.claude.com/docs/en/api/errors?sdk=http).

Each code below is the value of `error.details.error_code` in the response body.

- `claude_code_key_creator_not_member` (HTTP status 400)

  The API key belongs to the Claude Code workspace, and the user who created it is no longer a member of the organization or of that workspace.

- `organization_on_hold` (HTTP status 400)

  Anthropic has disabled the organization for trust and safety reasons. An organization disabled for any other reason, such as billing, does not get this code. `appeal_url`, when present, is where the organization can appeal.

## Example

```bash
curl https://api.anthropic.com/v1/skills/$SKILL_ID/versions/$VERSION \
    -X DELETE \
    -H 'anthropic-version: 2026-10-21' \
    -H "Authorization: Bearer $ANTHROPIC_API_KEY"
```

### Response (200)

```json
{
  "id": "id",
  "skill_version_id": "skill_version_id",
  "type": "skill_version_deleted"
}
```

## Example (Claude Platform on AWS)

```bash
curl https://aws-external-anthropic.$AWS_REGION.api.aws/v1/skills/$SKILL_ID/versions/$VERSION \
    -X DELETE \
    -H 'anthropic-version: 2026-10-21' \
    --aws-sigv4 "aws:amz:$AWS_REGION:aws-external-anthropic" \
    --user "$AWS_ACCESS_KEY_ID:$AWS_SECRET_ACCESS_KEY" \
    -H "x-amz-security-token: $AWS_SESSION_TOKEN" \
    -H "anthropic-workspace-id: $ANTHROPIC_AWS_WORKSPACE_ID"
```

## Example (Google Cloud, Anthropic managed)

```bash
curl https://claude.googleapis.com/v1/projects/$ANTHROPIC_GOOGLE_CLOUD_PROJECT/locations/global/workspaces/$ANTHROPIC_GOOGLE_CLOUD_WORKSPACE_ID/invoke/v1/skills/$SKILL_ID/versions/$VERSION \
    -X DELETE \
    -H 'anthropic-version: 2026-10-21' \
    -H "Authorization: Bearer $(gcloud auth application-default print-access-token)"
```

## Example (Microsoft Foundry)

```bash
curl https://$ANTHROPIC_FOUNDRY_RESOURCE.services.ai.azure.com/anthropic/v1/skills/$SKILL_ID/versions/$VERSION \
    -X DELETE \
    -H 'anthropic-version: 2026-10-21' \
    -H "api-key: $ANTHROPIC_FOUNDRY_API_KEY"
```