---
title: Get Skill
url: https://platform.claude.com/docs/en/api/skills/retrieve
---

# Get Skill

**GET** `/v1/skills/{skill_id}`

Get Skill

## Path parameters

- `skill_id: string`

  Unique identifier for the skill.

  The format and length of IDs may change over time.

## Headers

- `"anthropic-version": optional string`

  The version of the Claude API you want to use.

  Read more about versioning and our version history [here](https://platform.claude.com/docs/en/api/versioning?sdk=http).

- `"anthropic-workspace-id": optional string`

  Optional header to select the Workspace for this request. The value is a Workspace ID (for example, `wrkspc_011CZkZaBF1tNoB5wlCeusgy`).

  Only needed for credentials that can act on more than one Workspace. A credential that belongs to a specific Workspace may omit it; if sent, it must match that Workspace.

## Returns

- `Skill object`

  - `type: "skill"`

    Object type.

    For Skills, this is always `"skill"`.

    default: skill

  - `id: string`

    Unique identifier for the skill.

    The format and length of IDs may change over time.

  - `created_at: string`

    ISO 8601 timestamp of when the skill was created.

    format: date-time

  - `display_name: string`

    Human-readable, single-line label for the Skill. Maximum 255 characters.
    Always set: derived from the SKILL.md frontmatter `name` when omitted at
    creation. Not unique.

  - `latest_version_id: string`

    ID of the newest Skill Version — what `latest` references resolve to. Always set: a Skill holds at least one version.

  - `source: SkillSource`

    Where the Skill comes from.

    Possible values:

    * `"custom"`: authored by the platform user; private to their workspace
    * `"anthropic"`: published by Anthropic; shared and read-only
    * `"anthropic_example"`: Anthropic-published sample Skill
    * `"plugin"`: resolved from an installed plugin

    - `type: "custom" or "anthropic" or "anthropic_example" or "plugin"`

      Where the Skill comes from.

      Possible values:

      * `"custom"`: authored by the platform user; private to their workspace
      * `"anthropic"`: published by Anthropic; shared and read-only
      * `"anthropic_example"`: Anthropic-published sample Skill
      * `"plugin"`: resolved from an installed plugin

      - `"custom"`

      - `"anthropic"`

      - `"anthropic_example"`

      - `"plugin"`

  - `updated_at: string`

    ISO 8601 timestamp of when the skill was last updated.

    format: date-time

## Errors

Any method can also return the general [HTTP errors](https://platform.claude.com/docs/en/api/errors?sdk=http).

Each code below is the value of `error.details.error_code` in the response body.

- `claude_code_key_creator_not_member` (HTTP status 400)

  The API key belongs to the Claude Code workspace, and the user who created it is no longer a member of the organization or of that workspace.

- `organization_on_hold` (HTTP status 400)

  Anthropic has disabled the organization for trust and safety reasons. An organization disabled for any other reason, such as billing, does not get this code. `appeal_url`, when present, is where the organization can appeal.

## Example

```bash
curl https://api.anthropic.com/v1/skills/$SKILL_ID \
    -H 'anthropic-version: 2026-10-21' \
    -H "Authorization: Bearer $ANTHROPIC_API_KEY"
```

### Response (200)

```json
{
  "id": "skill_01JAbcdefghijklmnopqrstuvw",
  "created_at": "2024-10-30T23:58:27.427722Z",
  "display_name": "display_name",
  "latest_version_id": "latest_version_id",
  "source": {
    "type": "custom"
  },
  "type": "skill",
  "updated_at": "2024-10-30T23:58:27.427722Z"
}
```

## Example (Claude Platform on AWS)

```bash
curl https://aws-external-anthropic.$AWS_REGION.api.aws/v1/skills/$SKILL_ID \
    -H 'anthropic-version: 2026-10-21' \
    --aws-sigv4 "aws:amz:$AWS_REGION:aws-external-anthropic" \
    --user "$AWS_ACCESS_KEY_ID:$AWS_SECRET_ACCESS_KEY" \
    -H "x-amz-security-token: $AWS_SESSION_TOKEN" \
    -H "anthropic-workspace-id: $ANTHROPIC_AWS_WORKSPACE_ID"
```

## Example (Google Cloud, Anthropic managed)

```bash
curl https://claude.googleapis.com/v1/projects/$ANTHROPIC_GOOGLE_CLOUD_PROJECT/locations/global/workspaces/$ANTHROPIC_GOOGLE_CLOUD_WORKSPACE_ID/invoke/v1/skills/$SKILL_ID \
    -H 'anthropic-version: 2026-10-21' \
    -H "Authorization: Bearer $(gcloud auth application-default print-access-token)"
```

## Example (Microsoft Foundry)

```bash
curl https://$ANTHROPIC_FOUNDRY_RESOURCE.services.ai.azure.com/anthropic/v1/skills/$SKILL_ID \
    -H 'anthropic-version: 2026-10-21' \
    -H "api-key: $ANTHROPIC_FOUNDRY_API_KEY"
```