---
title: Get Skill Version
url: https://platform.claude.com/docs/en/api/skills/versions/retrieve
---

# Get Skill Version

**GET** `/v1/skills/{skill_id}/versions/{version}`

Get Skill Version

## Path parameters

- `skill_id: string`

  Unique identifier for the skill.

  The format and length of IDs may change over time.

- `version: string`

  Identifies the skill version: a version ID, or the literal `latest` for the skill's most recent version.

  Requests carrying the `skills-2025-10-02` beta header address versions by their Unix epoch timestamp instead (e.g., "1759178010641129").

## Headers

- `"anthropic-version": optional string`

  The version of the Claude API you want to use.

  Read more about versioning and our version history [here](https://platform.claude.com/docs/en/api/versioning?sdk=http).

- `"anthropic-workspace-id": optional string`

  Optional header to select the Workspace for this request. The value is a Workspace ID (for example, `wrkspc_011CZkZaBF1tNoB5wlCeusgy`).

  Only needed for credentials that can act on more than one Workspace. A credential that belongs to a specific Workspace may omit it; if sent, it must match that Workspace.

## Returns

- `SkillVersion object`

  - `type: "skill_version"`

    Object type.

    For Skill Versions, this is always `"skill_version"`.

    default: skill_version

  - `id: string`

    Unique identifier for this Skill Version. The id addresses the version in
    paths and pins it in references.

  - `created_at: string`

    ISO 8601 timestamp of when the skill was created.

    format: date-time

  - `description: string`

    Description of the skill version.

    This is extracted from the SKILL.md file in the skill upload.

  - `name: string`

    The Skill's immutable kebab-case slug, set at creation from the first
    upload's SKILL.md frontmatter `name` (or its enclosing directory). Every
    later upload must resolve to the same value. Also the top-level directory
    of the Skill's mounted files and the base name of a downloaded archive.

  - `skill_id: string`

    Unique identifier for the skill.

    The format and length of IDs may change over time.

## Errors

Any method can also return the general [HTTP errors](https://platform.claude.com/docs/en/api/errors?sdk=http).

Each code below is the value of `error.details.error_code` in the response body.

- `claude_code_key_creator_not_member` (HTTP status 400)

  The API key belongs to the Claude Code workspace, and the user who created it is no longer a member of the organization or of that workspace.

- `organization_on_hold` (HTTP status 400)

  Anthropic has disabled the organization for trust and safety reasons. An organization disabled for any other reason, such as billing, does not get this code. `appeal_url`, when present, is where the organization can appeal.

## Example

```bash
curl https://api.anthropic.com/v1/skills/$SKILL_ID/versions/$VERSION \
    -H 'anthropic-version: 2026-10-21' \
    -H "Authorization: Bearer $ANTHROPIC_API_KEY"
```

### Response (200)

```json
{
  "id": "id",
  "created_at": "2024-10-30T23:58:27.427722Z",
  "description": "description",
  "name": "name",
  "skill_id": "skill_01JAbcdefghijklmnopqrstuvw",
  "type": "skill_version"
}
```

## Example (Claude Platform on AWS)

```bash
curl https://aws-external-anthropic.$AWS_REGION.api.aws/v1/skills/$SKILL_ID/versions/$VERSION \
    -H 'anthropic-version: 2026-10-21' \
    --aws-sigv4 "aws:amz:$AWS_REGION:aws-external-anthropic" \
    --user "$AWS_ACCESS_KEY_ID:$AWS_SECRET_ACCESS_KEY" \
    -H "x-amz-security-token: $AWS_SESSION_TOKEN" \
    -H "anthropic-workspace-id: $ANTHROPIC_AWS_WORKSPACE_ID"
```

## Example (Google Cloud, Anthropic managed)

```bash
curl https://claude.googleapis.com/v1/projects/$ANTHROPIC_GOOGLE_CLOUD_PROJECT/locations/global/workspaces/$ANTHROPIC_GOOGLE_CLOUD_WORKSPACE_ID/invoke/v1/skills/$SKILL_ID/versions/$VERSION \
    -H 'anthropic-version: 2026-10-21' \
    -H "Authorization: Bearer $(gcloud auth application-default print-access-token)"
```

## Example (Microsoft Foundry)

```bash
curl https://$ANTHROPIC_FOUNDRY_RESOURCE.services.ai.azure.com/anthropic/v1/skills/$SKILL_ID/versions/$VERSION \
    -H 'anthropic-version: 2026-10-21' \
    -H "api-key: $ANTHROPIC_FOUNDRY_API_KEY"
```