---
title: List Skill Versions
url: https://platform.claude.com/docs/en/api/skills/versions/list
---

# List Skill Versions

**GET** `/v1/skills/{skill_id}/versions`

List Skill Versions

## Path parameters

- `skill_id: string`

  Unique identifier for the skill.

  The format and length of IDs may change over time.

## Query parameters

- `limit: optional number`

  Number of results to return per page.

  Ranges from `1` to `1000`. Defaults to `20`.

  default: 20, minimum: 1, maximum: 1000

- `page: optional string`

  Optionally set to the `next_page` token from the previous response.

## Headers

- `"anthropic-version": optional string`

  The version of the Claude API you want to use.

  Read more about versioning and our version history [here](https://platform.claude.com/docs/en/api/versioning?sdk=http).

- `"anthropic-workspace-id": optional string`

  Optional header to select the Workspace for this request. The value is a Workspace ID (for example, `wrkspc_011CZkZaBF1tNoB5wlCeusgy`).

  Only needed for credentials that can act on more than one Workspace. A credential that belongs to a specific Workspace may omit it; if sent, it must match that Workspace.

## Returns

- `data: array of SkillVersion`

  List of skills.

  - `type: "skill_version"`

    Object type.

    For Skill Versions, this is always `"skill_version"`.

    default: skill_version

  - `id: string`

    Unique identifier for this Skill Version. The id addresses the version in
    paths and pins it in references.

  - `created_at: string`

    ISO 8601 timestamp of when the skill was created.

    format: date-time

  - `description: string`

    Description of the skill version.

    This is extracted from the SKILL.md file in the skill upload.

  - `name: string`

    The Skill's immutable kebab-case slug, set at creation from the first
    upload's SKILL.md frontmatter `name` (or its enclosing directory). Every
    later upload must resolve to the same value. Also the top-level directory
    of the Skill's mounted files and the base name of a downloaded archive.

  - `skill_id: string`

    Unique identifier for the skill.

    The format and length of IDs may change over time.

- `next_page: string or null`

  Token for fetching the next page of results.

  If `null`, there are no more results available. Pass this value to the `page` parameter in the next request to get the next page.

## Errors

Any method can also return the general [HTTP errors](https://platform.claude.com/docs/en/api/errors?sdk=http).

Each code below is the value of `error.details.error_code` in the response body.

- `claude_code_key_creator_not_member` (HTTP status 400)

  The API key belongs to the Claude Code workspace, and the user who created it is no longer a member of the organization or of that workspace.

- `organization_on_hold` (HTTP status 400)

  Anthropic has disabled the organization for trust and safety reasons. An organization disabled for any other reason, such as billing, does not get this code. `appeal_url`, when present, is where the organization can appeal.

## Example

```bash
curl https://api.anthropic.com/v1/skills/$SKILL_ID/versions \
    -H 'anthropic-version: 2026-10-21' \
    -H "Authorization: Bearer $ANTHROPIC_API_KEY"
```

### Response (200)

```json
{
  "data": [
    {
      "id": "id",
      "created_at": "2024-10-30T23:58:27.427722Z",
      "description": "description",
      "name": "name",
      "skill_id": "skill_01JAbcdefghijklmnopqrstuvw",
      "type": "skill_version"
    }
  ],
  "next_page": "next_page"
}
```

## Example (Claude Platform on AWS)

```bash
curl https://aws-external-anthropic.$AWS_REGION.api.aws/v1/skills/$SKILL_ID/versions \
    -H 'anthropic-version: 2026-10-21' \
    --aws-sigv4 "aws:amz:$AWS_REGION:aws-external-anthropic" \
    --user "$AWS_ACCESS_KEY_ID:$AWS_SECRET_ACCESS_KEY" \
    -H "x-amz-security-token: $AWS_SESSION_TOKEN" \
    -H "anthropic-workspace-id: $ANTHROPIC_AWS_WORKSPACE_ID"
```

## Example (Google Cloud, Anthropic managed)

```bash
curl https://claude.googleapis.com/v1/projects/$ANTHROPIC_GOOGLE_CLOUD_PROJECT/locations/global/workspaces/$ANTHROPIC_GOOGLE_CLOUD_WORKSPACE_ID/invoke/v1/skills/$SKILL_ID/versions \
    -H 'anthropic-version: 2026-10-21' \
    -H "Authorization: Bearer $(gcloud auth application-default print-access-token)"
```

## Example (Microsoft Foundry)

```bash
curl https://$ANTHROPIC_FOUNDRY_RESOURCE.services.ai.azure.com/anthropic/v1/skills/$SKILL_ID/versions \
    -H 'anthropic-version: 2026-10-21' \
    -H "api-key: $ANTHROPIC_FOUNDRY_API_KEY"
```