---
title: List Skills
url: https://platform.claude.com/docs/en/api/skills/list
---

# List Skills

**GET** `/v1/skills`

List Skills

## Query parameters

- `limit: optional number`

  Number of results to return per page.

  Ranges from `1` to `1000`. Defaults to `20`.

  default: 20, minimum: 1, maximum: 1000

- `page: optional string`

  Pagination token for fetching a specific page of results.

  Pass the value from a previous response's `next_page` field to get the next page of results.

- `source: optional string`

  Filter skills by source.

  If provided, only skills from the specified source will be returned:

  * `"custom"`: only return user-created skills
  * `"anthropic"`: only return Anthropic-created skills

## Headers

- `"anthropic-version": optional string`

  The version of the Claude API you want to use.

  Read more about versioning and our version history [here](https://platform.claude.com/docs/en/api/versioning?sdk=http).

- `"anthropic-workspace-id": optional string`

  Optional header to select the Workspace for this request. The value is a Workspace ID (for example, `wrkspc_011CZkZaBF1tNoB5wlCeusgy`).

  Only needed for credentials that can act on more than one Workspace. A credential that belongs to a specific Workspace may omit it; if sent, it must match that Workspace.

## Returns

- `data: array of Skill`

  List of skills.

  - `type: "skill"`

    Object type.

    For Skills, this is always `"skill"`.

    default: skill

  - `id: string`

    Unique identifier for the skill.

    The format and length of IDs may change over time.

  - `created_at: string`

    ISO 8601 timestamp of when the skill was created.

    format: date-time

  - `display_name: string`

    Human-readable, single-line label for the Skill. Maximum 255 characters.
    Always set: derived from the SKILL.md frontmatter `name` when omitted at
    creation. Not unique.

  - `latest_version_id: string`

    ID of the newest Skill Version — what `latest` references resolve to. Always set: a Skill holds at least one version.

  - `source: SkillSource`

    Where the Skill comes from.

    Possible values:

    * `"custom"`: authored by the platform user; private to their workspace
    * `"anthropic"`: published by Anthropic; shared and read-only
    * `"anthropic_example"`: Anthropic-published sample Skill
    * `"plugin"`: resolved from an installed plugin

    - `type: "custom" or "anthropic" or "anthropic_example" or "plugin"`

      Where the Skill comes from.

      Possible values:

      * `"custom"`: authored by the platform user; private to their workspace
      * `"anthropic"`: published by Anthropic; shared and read-only
      * `"anthropic_example"`: Anthropic-published sample Skill
      * `"plugin"`: resolved from an installed plugin

      - `"custom"`

      - `"anthropic"`

      - `"anthropic_example"`

      - `"plugin"`

  - `updated_at: string`

    ISO 8601 timestamp of when the skill was last updated.

    format: date-time

- `next_page: string or null`

  Token for fetching the next page of results.

  If `null`, there are no more results available. Pass this value to the `page` parameter in the next request to get the next page.

## Errors

Any method can also return the general [HTTP errors](https://platform.claude.com/docs/en/api/errors?sdk=http).

Each code below is the value of `error.details.error_code` in the response body.

- `claude_code_key_creator_not_member` (HTTP status 400)

  The API key belongs to the Claude Code workspace, and the user who created it is no longer a member of the organization or of that workspace.

- `organization_on_hold` (HTTP status 400)

  Anthropic has disabled the organization for trust and safety reasons. An organization disabled for any other reason, such as billing, does not get this code. `appeal_url`, when present, is where the organization can appeal.

## Example

```bash
curl https://api.anthropic.com/v1/skills \
    -H 'anthropic-version: 2026-10-21' \
    -H "Authorization: Bearer $ANTHROPIC_API_KEY"
```

### Response (200)

```json
{
  "data": [
    {
      "id": "skill_01JAbcdefghijklmnopqrstuvw",
      "created_at": "2024-10-30T23:58:27.427722Z",
      "display_name": "display_name",
      "latest_version_id": "latest_version_id",
      "source": {
        "type": "custom"
      },
      "type": "skill",
      "updated_at": "2024-10-30T23:58:27.427722Z"
    }
  ],
  "next_page": "next_page"
}
```

## Example (Claude Platform on AWS)

```bash
curl https://aws-external-anthropic.$AWS_REGION.api.aws/v1/skills \
    -H 'anthropic-version: 2026-10-21' \
    --aws-sigv4 "aws:amz:$AWS_REGION:aws-external-anthropic" \
    --user "$AWS_ACCESS_KEY_ID:$AWS_SECRET_ACCESS_KEY" \
    -H "x-amz-security-token: $AWS_SESSION_TOKEN" \
    -H "anthropic-workspace-id: $ANTHROPIC_AWS_WORKSPACE_ID"
```

## Example (Google Cloud, Anthropic managed)

```bash
curl https://claude.googleapis.com/v1/projects/$ANTHROPIC_GOOGLE_CLOUD_PROJECT/locations/global/workspaces/$ANTHROPIC_GOOGLE_CLOUD_WORKSPACE_ID/invoke/v1/skills \
    -H 'anthropic-version: 2026-10-21' \
    -H "Authorization: Bearer $(gcloud auth application-default print-access-token)"
```

## Example (Microsoft Foundry)

```bash
curl https://$ANTHROPIC_FOUNDRY_RESOURCE.services.ai.azure.com/anthropic/v1/skills \
    -H 'anthropic-version: 2026-10-21' \
    -H "api-key: $ANTHROPIC_FOUNDRY_API_KEY"
```