---
title: Versions
url: https://platform.claude.com/docs/en/api/skills/versions
---

# Versions

## Create Skill Version

**POST** `/v1/skills/{skill_id}/versions`

Create Skill Version

### Path parameters

- `skill_id: string`

  Unique identifier for the skill.

  The format and length of IDs may change over time.

### Headers

- `"anthropic-version": optional string`

  The version of the Claude API you want to use.

  Read more about versioning and our version history [here](https://platform.claude.com/docs/en/api/versioning?sdk=http).

- `"anthropic-workspace-id": optional string`

  Optional header to select the Workspace for this request. The value is a Workspace ID (for example, `wrkspc_011CZkZaBF1tNoB5wlCeusgy`).

  Only needed for credentials that can act on more than one Workspace. A credential that belongs to a specific Workspace may omit it; if sent, it must match that Workspace.

### Body parameters (form-data)

- `"files[]": array of file`

  Files to upload for the skill.

  All files must be in the same top-level directory and must include a SKILL.md file at the root of that directory.

### Returns

- `SkillVersion object`

  - `type: "skill_version"`

    Object type.

    For Skill Versions, this is always `"skill_version"`.

    default: skill_version

  - `id: string`

    Unique identifier for this Skill Version. The id addresses the version in
    paths and pins it in references.

  - `created_at: string`

    ISO 8601 timestamp of when the skill was created.

    format: date-time

  - `description: string`

    Description of the skill version.

    This is extracted from the SKILL.md file in the skill upload.

  - `name: string`

    The Skill's immutable kebab-case slug, set at creation from the first
    upload's SKILL.md frontmatter `name` (or its enclosing directory). Every
    later upload must resolve to the same value. Also the top-level directory
    of the Skill's mounted files and the base name of a downloaded archive.

  - `skill_id: string`

    Unique identifier for the skill.

    The format and length of IDs may change over time.

### Errors

Any method can also return the general [HTTP errors](https://platform.claude.com/docs/en/api/errors?sdk=http).

Each code below is the value of `error.details.error_code` in the response body.

- `claude_code_key_creator_not_member` (HTTP status 400)

  The API key belongs to the Claude Code workspace, and the user who created it is no longer a member of the organization or of that workspace.

- `cmek_key_disabled` (HTTP status 400)

  The workspace's customer-managed encryption key is disabled or revoked. Re-enable the key, then retry.

- `cmek_key_network_blocked` (HTTP status 400)

  The key management service's network access controls blocked the request to the workspace's customer-managed encryption key. The key itself may be healthy.

- `organization_on_hold` (HTTP status 400)

  Anthropic has disabled the organization for trust and safety reasons. An organization disabled for any other reason, such as billing, does not get this code. `appeal_url`, when present, is where the organization can appeal.

- `storage_quota_exceeded` (HTTP status 400)

  The organization's file storage quota is exhausted. Delete files to free up space, then retry the upload.

- `cmek_context_unavailable` (HTTP status 503)

  The workspace's encryption settings could not be read, so the request was refused. Retry in a few minutes.

### Example

```bash
curl https://api.anthropic.com/v1/skills/$SKILL_ID/versions \
    -H 'Content-Type: multipart/form-data' \
    -H 'anthropic-version: 2026-10-21' \
    -H "Authorization: Bearer $ANTHROPIC_API_KEY" \
    -F 'files[]=@/path/to/file'
```

#### Response (200)

```json
{
  "id": "id",
  "created_at": "2024-10-30T23:58:27.427722Z",
  "description": "description",
  "name": "name",
  "skill_id": "skill_01JAbcdefghijklmnopqrstuvw",
  "type": "skill_version"
}
```

### Example (Claude Platform on AWS)

```bash
curl https://aws-external-anthropic.$AWS_REGION.api.aws/v1/skills/$SKILL_ID/versions \
    -H 'Content-Type: multipart/form-data' \
    -H 'anthropic-version: 2026-10-21' \
    -H "Authorization: Bearer $ANTHROPIC_AWS_API_KEY" \
    -H "anthropic-workspace-id: $ANTHROPIC_AWS_WORKSPACE_ID" \
    -F 'files[]=@/path/to/file'
```

### Example (Google Cloud, Anthropic managed)

```bash
curl https://claude.googleapis.com/v1/projects/$ANTHROPIC_GOOGLE_CLOUD_PROJECT/locations/global/workspaces/$ANTHROPIC_GOOGLE_CLOUD_WORKSPACE_ID/invoke/v1/skills/$SKILL_ID/versions \
    -H 'Content-Type: multipart/form-data' \
    -H 'anthropic-version: 2026-10-21' \
    -H "Authorization: Bearer $(gcloud auth application-default print-access-token)" \
    -F 'files[]=@/path/to/file'
```

### Example (Microsoft Foundry)

```bash
curl https://$ANTHROPIC_FOUNDRY_RESOURCE.services.ai.azure.com/anthropic/v1/skills/$SKILL_ID/versions \
    -H 'Content-Type: multipart/form-data' \
    -H 'anthropic-version: 2026-10-21' \
    -H "api-key: $ANTHROPIC_FOUNDRY_API_KEY" \
    -F 'files[]=@/path/to/file'
```

## List Skill Versions

**GET** `/v1/skills/{skill_id}/versions`

List Skill Versions

### Path parameters

- `skill_id: string`

  Unique identifier for the skill.

  The format and length of IDs may change over time.

### Query parameters

- `limit: optional number`

  Number of results to return per page.

  Ranges from `1` to `1000`. Defaults to `20`.

  default: 20, minimum: 1, maximum: 1000

- `page: optional string`

  Optionally set to the `next_page` token from the previous response.

### Headers

- `"anthropic-version": optional string`

  The version of the Claude API you want to use.

  Read more about versioning and our version history [here](https://platform.claude.com/docs/en/api/versioning?sdk=http).

- `"anthropic-workspace-id": optional string`

  Optional header to select the Workspace for this request. The value is a Workspace ID (for example, `wrkspc_011CZkZaBF1tNoB5wlCeusgy`).

  Only needed for credentials that can act on more than one Workspace. A credential that belongs to a specific Workspace may omit it; if sent, it must match that Workspace.

### Returns

- `data: array of SkillVersion`

  List of skills.

  - `type: "skill_version"`

    Object type.

    For Skill Versions, this is always `"skill_version"`.

    default: skill_version

  - `id: string`

    Unique identifier for this Skill Version. The id addresses the version in
    paths and pins it in references.

  - `created_at: string`

    ISO 8601 timestamp of when the skill was created.

    format: date-time

  - `description: string`

    Description of the skill version.

    This is extracted from the SKILL.md file in the skill upload.

  - `name: string`

    The Skill's immutable kebab-case slug, set at creation from the first
    upload's SKILL.md frontmatter `name` (or its enclosing directory). Every
    later upload must resolve to the same value. Also the top-level directory
    of the Skill's mounted files and the base name of a downloaded archive.

  - `skill_id: string`

    Unique identifier for the skill.

    The format and length of IDs may change over time.

- `next_page: string or null`

  Token for fetching the next page of results.

  If `null`, there are no more results available. Pass this value to the `page` parameter in the next request to get the next page.

### Errors

Any method can also return the general [HTTP errors](https://platform.claude.com/docs/en/api/errors?sdk=http).

Each code below is the value of `error.details.error_code` in the response body.

- `claude_code_key_creator_not_member` (HTTP status 400)

  The API key belongs to the Claude Code workspace, and the user who created it is no longer a member of the organization or of that workspace.

- `organization_on_hold` (HTTP status 400)

  Anthropic has disabled the organization for trust and safety reasons. An organization disabled for any other reason, such as billing, does not get this code. `appeal_url`, when present, is where the organization can appeal.

### Example

```bash
curl https://api.anthropic.com/v1/skills/$SKILL_ID/versions \
    -H 'anthropic-version: 2026-10-21' \
    -H "Authorization: Bearer $ANTHROPIC_API_KEY"
```

#### Response (200)

```json
{
  "data": [
    {
      "id": "id",
      "created_at": "2024-10-30T23:58:27.427722Z",
      "description": "description",
      "name": "name",
      "skill_id": "skill_01JAbcdefghijklmnopqrstuvw",
      "type": "skill_version"
    }
  ],
  "next_page": "next_page"
}
```

### Example (Claude Platform on AWS)

```bash
curl https://aws-external-anthropic.$AWS_REGION.api.aws/v1/skills/$SKILL_ID/versions \
    -H 'anthropic-version: 2026-10-21' \
    --aws-sigv4 "aws:amz:$AWS_REGION:aws-external-anthropic" \
    --user "$AWS_ACCESS_KEY_ID:$AWS_SECRET_ACCESS_KEY" \
    -H "x-amz-security-token: $AWS_SESSION_TOKEN" \
    -H "anthropic-workspace-id: $ANTHROPIC_AWS_WORKSPACE_ID"
```

### Example (Google Cloud, Anthropic managed)

```bash
curl https://claude.googleapis.com/v1/projects/$ANTHROPIC_GOOGLE_CLOUD_PROJECT/locations/global/workspaces/$ANTHROPIC_GOOGLE_CLOUD_WORKSPACE_ID/invoke/v1/skills/$SKILL_ID/versions \
    -H 'anthropic-version: 2026-10-21' \
    -H "Authorization: Bearer $(gcloud auth application-default print-access-token)"
```

### Example (Microsoft Foundry)

```bash
curl https://$ANTHROPIC_FOUNDRY_RESOURCE.services.ai.azure.com/anthropic/v1/skills/$SKILL_ID/versions \
    -H 'anthropic-version: 2026-10-21' \
    -H "api-key: $ANTHROPIC_FOUNDRY_API_KEY"
```

## Get Skill Version

**GET** `/v1/skills/{skill_id}/versions/{version}`

Get Skill Version

### Path parameters

- `skill_id: string`

  Unique identifier for the skill.

  The format and length of IDs may change over time.

- `version: string`

  Identifies the skill version: a version ID, or the literal `latest` for the skill's most recent version.

  Requests carrying the `skills-2025-10-02` beta header address versions by their Unix epoch timestamp instead (e.g., "1759178010641129").

### Headers

- `"anthropic-version": optional string`

  The version of the Claude API you want to use.

  Read more about versioning and our version history [here](https://platform.claude.com/docs/en/api/versioning?sdk=http).

- `"anthropic-workspace-id": optional string`

  Optional header to select the Workspace for this request. The value is a Workspace ID (for example, `wrkspc_011CZkZaBF1tNoB5wlCeusgy`).

  Only needed for credentials that can act on more than one Workspace. A credential that belongs to a specific Workspace may omit it; if sent, it must match that Workspace.

### Returns

- `SkillVersion object`

  - `type: "skill_version"`

    Object type.

    For Skill Versions, this is always `"skill_version"`.

    default: skill_version

  - `id: string`

    Unique identifier for this Skill Version. The id addresses the version in
    paths and pins it in references.

  - `created_at: string`

    ISO 8601 timestamp of when the skill was created.

    format: date-time

  - `description: string`

    Description of the skill version.

    This is extracted from the SKILL.md file in the skill upload.

  - `name: string`

    The Skill's immutable kebab-case slug, set at creation from the first
    upload's SKILL.md frontmatter `name` (or its enclosing directory). Every
    later upload must resolve to the same value. Also the top-level directory
    of the Skill's mounted files and the base name of a downloaded archive.

  - `skill_id: string`

    Unique identifier for the skill.

    The format and length of IDs may change over time.

### Errors

Any method can also return the general [HTTP errors](https://platform.claude.com/docs/en/api/errors?sdk=http).

Each code below is the value of `error.details.error_code` in the response body.

- `claude_code_key_creator_not_member` (HTTP status 400)

  The API key belongs to the Claude Code workspace, and the user who created it is no longer a member of the organization or of that workspace.

- `organization_on_hold` (HTTP status 400)

  Anthropic has disabled the organization for trust and safety reasons. An organization disabled for any other reason, such as billing, does not get this code. `appeal_url`, when present, is where the organization can appeal.

### Example

```bash
curl https://api.anthropic.com/v1/skills/$SKILL_ID/versions/$VERSION \
    -H 'anthropic-version: 2026-10-21' \
    -H "Authorization: Bearer $ANTHROPIC_API_KEY"
```

#### Response (200)

```json
{
  "id": "id",
  "created_at": "2024-10-30T23:58:27.427722Z",
  "description": "description",
  "name": "name",
  "skill_id": "skill_01JAbcdefghijklmnopqrstuvw",
  "type": "skill_version"
}
```

### Example (Claude Platform on AWS)

```bash
curl https://aws-external-anthropic.$AWS_REGION.api.aws/v1/skills/$SKILL_ID/versions/$VERSION \
    -H 'anthropic-version: 2026-10-21' \
    --aws-sigv4 "aws:amz:$AWS_REGION:aws-external-anthropic" \
    --user "$AWS_ACCESS_KEY_ID:$AWS_SECRET_ACCESS_KEY" \
    -H "x-amz-security-token: $AWS_SESSION_TOKEN" \
    -H "anthropic-workspace-id: $ANTHROPIC_AWS_WORKSPACE_ID"
```

### Example (Google Cloud, Anthropic managed)

```bash
curl https://claude.googleapis.com/v1/projects/$ANTHROPIC_GOOGLE_CLOUD_PROJECT/locations/global/workspaces/$ANTHROPIC_GOOGLE_CLOUD_WORKSPACE_ID/invoke/v1/skills/$SKILL_ID/versions/$VERSION \
    -H 'anthropic-version: 2026-10-21' \
    -H "Authorization: Bearer $(gcloud auth application-default print-access-token)"
```

### Example (Microsoft Foundry)

```bash
curl https://$ANTHROPIC_FOUNDRY_RESOURCE.services.ai.azure.com/anthropic/v1/skills/$SKILL_ID/versions/$VERSION \
    -H 'anthropic-version: 2026-10-21' \
    -H "api-key: $ANTHROPIC_FOUNDRY_API_KEY"
```

## Delete Skill Version

**DELETE** `/v1/skills/{skill_id}/versions/{version}`

Delete Skill Version

### Path parameters

- `skill_id: string`

  Unique identifier for the skill.

  The format and length of IDs may change over time.

- `version: string`

  Identifies the skill version by its version ID.

  Requests carrying the `skills-2025-10-02` beta header address versions by their Unix epoch timestamp instead (e.g., "1759178010641129").

### Headers

- `"anthropic-version": optional string`

  The version of the Claude API you want to use.

  Read more about versioning and our version history [here](https://platform.claude.com/docs/en/api/versioning?sdk=http).

- `"anthropic-workspace-id": optional string`

  Optional header to select the Workspace for this request. The value is a Workspace ID (for example, `wrkspc_011CZkZaBF1tNoB5wlCeusgy`).

  Only needed for credentials that can act on more than one Workspace. A credential that belongs to a specific Workspace may omit it; if sent, it must match that Workspace.

### Returns

- `DeletedSkillVersion object`

  - `type: "skill_version_deleted"`

    Deleted object type.

    For Skill Versions, this is always `"skill_version_deleted"`.

    default: skill_version_deleted

  - `skill_version_id: string`

    ID of the deleted Skill Version.

  - `id: string`

    **Deprecated**: Use `skill_version_id` instead; `id` always has the same value.

    Unique identifier for this Skill Version. The id addresses the version in
    paths and pins it in references.

### Errors

Any method can also return the general [HTTP errors](https://platform.claude.com/docs/en/api/errors?sdk=http).

Each code below is the value of `error.details.error_code` in the response body.

- `claude_code_key_creator_not_member` (HTTP status 400)

  The API key belongs to the Claude Code workspace, and the user who created it is no longer a member of the organization or of that workspace.

- `organization_on_hold` (HTTP status 400)

  Anthropic has disabled the organization for trust and safety reasons. An organization disabled for any other reason, such as billing, does not get this code. `appeal_url`, when present, is where the organization can appeal.

### Example

```bash
curl https://api.anthropic.com/v1/skills/$SKILL_ID/versions/$VERSION \
    -X DELETE \
    -H 'anthropic-version: 2026-10-21' \
    -H "Authorization: Bearer $ANTHROPIC_API_KEY"
```

#### Response (200)

```json
{
  "id": "id",
  "skill_version_id": "skill_version_id",
  "type": "skill_version_deleted"
}
```

### Example (Claude Platform on AWS)

```bash
curl https://aws-external-anthropic.$AWS_REGION.api.aws/v1/skills/$SKILL_ID/versions/$VERSION \
    -X DELETE \
    -H 'anthropic-version: 2026-10-21' \
    --aws-sigv4 "aws:amz:$AWS_REGION:aws-external-anthropic" \
    --user "$AWS_ACCESS_KEY_ID:$AWS_SECRET_ACCESS_KEY" \
    -H "x-amz-security-token: $AWS_SESSION_TOKEN" \
    -H "anthropic-workspace-id: $ANTHROPIC_AWS_WORKSPACE_ID"
```

### Example (Google Cloud, Anthropic managed)

```bash
curl https://claude.googleapis.com/v1/projects/$ANTHROPIC_GOOGLE_CLOUD_PROJECT/locations/global/workspaces/$ANTHROPIC_GOOGLE_CLOUD_WORKSPACE_ID/invoke/v1/skills/$SKILL_ID/versions/$VERSION \
    -X DELETE \
    -H 'anthropic-version: 2026-10-21' \
    -H "Authorization: Bearer $(gcloud auth application-default print-access-token)"
```

### Example (Microsoft Foundry)

```bash
curl https://$ANTHROPIC_FOUNDRY_RESOURCE.services.ai.azure.com/anthropic/v1/skills/$SKILL_ID/versions/$VERSION \
    -X DELETE \
    -H 'anthropic-version: 2026-10-21' \
    -H "api-key: $ANTHROPIC_FOUNDRY_API_KEY"
```

## Domain types

### Deleted Skill Version

- `DeletedSkillVersion object`

  - `type: "skill_version_deleted"`

    Deleted object type.

    For Skill Versions, this is always `"skill_version_deleted"`.

    default: skill_version_deleted

  - `skill_version_id: string`

    ID of the deleted Skill Version.

  - `id: string`

    **Deprecated**: Use `skill_version_id` instead; `id` always has the same value.

    Unique identifier for this Skill Version. The id addresses the version in
    paths and pins it in references.

### Skill Version

- `SkillVersion object`

  - `type: "skill_version"`

    Object type.

    For Skill Versions, this is always `"skill_version"`.

    default: skill_version

  - `id: string`

    Unique identifier for this Skill Version. The id addresses the version in
    paths and pins it in references.

  - `created_at: string`

    ISO 8601 timestamp of when the skill was created.

    format: date-time

  - `description: string`

    Description of the skill version.

    This is extracted from the SKILL.md file in the skill upload.

  - `name: string`

    The Skill's immutable kebab-case slug, set at creation from the first
    upload's SKILL.md frontmatter `name` (or its enclosing directory). Every
    later upload must resolve to the same value. Also the top-level directory
    of the Skill's mounted files and the base name of a downloaded archive.

  - `skill_id: string`

    Unique identifier for the skill.

    The format and length of IDs may change over time.